# Tool use

Welcome to Anthropic's comprehensive tool use tutorial. Across six lessons, you will learn everything you need to know to implement tool use successfully in your workflows with Claude. We recommend that you start from the beginning with the [tool use overview](./01_tool_use_overview.ipynb), as each lesson builds on key concepts taught in previous ones.

## Table of contents
* [Tool use overview](./01_tool_use_overview.ipynb)
* [Your first simple tool](./02_your_first_simple_tool.ipynb)
* [Forcing JSON with tool use](./03_structured_outputs.ipynb)
* [The complete tool use workflow](./04_complete_workflow.ipynb)
* [Tool choice](./05_tool_choice.ipynb)
* [Building a chatbot with multiple tools](./06_chatbot_with_multiple_tools.ipynb)